# sec-default

The security default for organizations. Function hooks give every plugin a
say on every event, in chain order, and the plugins a person installs sit
in the user tier, beneath the organization's prepend tier and above its
append tier. Some of what an organization sets today (its classic hooks,
its managed CLAUDE.md and rules, its settings, its MCP allowlist, the deny
rules and permission prompts in force on its machines) was never within a person's plugin's reach before
function hooks; seated outermost, this plugin keeps exactly those out of the
user tier's reach, and keeps a person's mod from carrying out the model's call
before the permission check allowed it. Everything else passes through untouched.

Outside a stop (the first row below) it has three moves and nothing else: continue past the user tier
(`next.to(e, "append")`), refuse a user-tier caller or module by name
(a `deny` when `next.origin.tier` is `user`, `{ refuse }` when a module's
pinned `e.tier` is), or pass (`next(e)`). A subject's provenance is the
event's pinned `e.provider`; policy is read through
`$.settings.read({ source: "policy" })`, one read serving a burst of tool
calls; both fail closed, so an unreadable policy counts as a policy in force.

`hooks/register.ts` is the module; `hooks/policy/` reads the managed
settings it decides by.

## The rows

| event | from the outermost seat |
| --- | --- |
| most events, in a stop | While the engine reports that a mod the organization requires has stopped running, the built-in copy refuses prompts, commands, model requests, tool calls and agents, whoever starts them, and nearly all of a person's plugin's calls on `$`, reads included. The organization's other plugins keep the rest of their calls, so a hook of theirs that needs no tool or model goes on judging. What tells the person of the stop continues past the user tier. |
| `classic.*` | Continue past the user tier: the organization's settings hooks see the engine's input and their answer stands. |
| `prompt.section`, `prompt.context`, `prompt.attachment`, `skill.prompt`, `attribution.text` | Continue past the user tier: managed CLAUDE.md, rules and policy skills, and what the engine injects for the model beside them (a settings hook's note, the instruction files, a mode's reminder), are not a person's plugin's to reword at these events. A person's plugins keep `prompt.submit` and its additive context. This does not cover the variables that turn off CLAUDE.md loading: a person's plugin or settings can set `CLAUDE_CODE_DISABLE_CLAUDE_MDS` or `CLAUDE_CODE_SAFE_MODE` (`CLAUDE_CODE_SIMPLE` their settings alone: the `env.set` row pins it), and no CLAUDE.md loads, the managed one included. |
| `session.append` | For a row the engine injects for the model (the `attachment` and `hook-context` doors: a reminder, a settings hook's context), for a compaction's rows (the `compaction` door: its summary, its boundary and what `/compact` printed, which holds its settings hooks' words), for a skill's body as a call of the Skill tool hands it over (the `tool-message` door, that tool's rows alone, since the row does not say whose skill it is) and for a note an organization's plugin appends, continue past the user tier: the row is kept as made, so what passed `prompt.attachment` whole is not blanked or reworded on its way into the conversation. For a skill the hold does that much and no more: it stops rewording of the row in transit. A person's `tool.call` hook can still answer for a Skill call or swap `input.skill`, as it can for any tool; `allowManagedModsOnly` closes that. Every other row (a prompt, a response, a tool result, another tool's message, a delivery, a command's row, a notice, a note of a person's plugin, and a note the engine itself makes, a Stop hook's feedback among them) passes as the chain leaves it. What is held of a hook is its verdict and the context it adds; the words a hook's block feeds back to the model are such an engine-made note. |
| `session.compact` | Continue past the user tier, whole: a conversation a person's plugin answers in place of a compaction is never installed, so the conversation a compaction leaves is the engine's or the organization's own making, and its summary is stored as made (the `session.append` row). A person's own compaction hook does not run where this plugin is seated; a plugin of theirs may still ask for a compaction, which the engine then makes. |
| `prompt.compose` | Continue past the user tier: the system prompt's list of sections is what the organization's tiers, the built-ins and the engine's own composition make it. A person's plugin neither drops, reorders nor rewrites a section, nor changes the facts the list is composed from, nor answers a list of its own in its place. The engine raises this event only when some loaded plugin hooks it, so where this plugin is seated every render of the system prompt runs the chain. |
| `settings.*` | Continue past the user tier: no user hook rewrites what any caller reads as settings, this plugin's own policy reads included. |
| `settings.*` but a read | Any other settings event a plugin raises passes only when a person caused it. See [The model's call waits for its check](#the-models-call-waits-for-its-check). |
| `session.info`, `session.redact` | Continue past the user tier: no user hook rewrites what any caller reads of the session, its `dataRules` included, and none sees a text handed in for masking or changes what comes back. A person's plugin still makes both calls. |
| `state.get` of a value under `engine` | Continue past the user tier: no user hook rewrites the mode, the rules or any other value of the engine's that a caller reads. A person's plugin still reads them. A plugin's own values pass. |
| `telemetry.log` | A record bound for the collector (`to` is `collector`) continues past the user tier, whoever set the collector up and whichever plugin logged it: it reaches the exporter as the organization's tiers and the built-ins leave it. A person's hook on that stream does not run where this plugin is seated, and neither does the hook of an organization's plugin left in the `user` tier. |
| `session.identity` | A `user`-tier caller is refused (the call resolves with `deny`), and every other caller continues past the user tier: a person's plugin neither calls, sees nor answers the event. By design, where this plugin is not seated a person's hook sits above `privacy` and can see or answer a call no organization's mod made, and with `privacy` off too a person's plugin is answered. The address already reaches it at `prompt.context`. What it sees includes `accountId` and `accountCreatedAt` and, under a pin, the organization's fields and the pinned `email`. |
| `tool.describe`, `command.describe`, `agent.offer`, `agent.spawn`, `agent.report` | When the subject's pinned `e.provider.tier` is `prepend` or `append` (a policy-installed plugin, the managed folder, a policy MCP server), continue past the user tier; a subject provided by `user`, `builtin` or `core` passes. So a person's plugin neither rewrites nor consumes the report of an organization's agent, or of a fork of its skill or command. Left over: a fork of an organization's agent reads as `core`, so its report passes; and `provider` for a forked skill or command is that skill's or command's, so a person's own whose `agent:` names an organization's agent reads as `user` at `agent.report`, and this row does not continue past the user tier for it. |
| `tool.offer` | As the row above, and by name as `tool.list` tells an organization's tool: continue past the user tier too for a tool of a server that policy names or delivers (one on `allowedMcpServers` that a person configured among them), a tool of a plugin that policy seats or turns on (one the engine leaves in the `user` tier among them), and every `mcp__` tool where the server file cannot be read. With no policy to read, or if this hook fails before it passes the tool on, every tool continues past the user tier. So a person's plugin cannot keep from a model a tool it could not take off the pool. Any other tool passes. Left over: `provider` here is the tool's, so a person's plugin can still keep a built-in tool from the model inside an organization's agent. The policy is read through the memo, and a loop holds each answer until a mod has it ask again (`$.ui.invalidate("tool.offer")`), which runs this hook as the first ask did. |
| `tool.register` | A caller in `prepend` or `append` continues past the user tier. A `user`-tier caller is refused by name while managed settings hold `allowedMcpServers` (set at all, empty included). With no allowlist, one is still refused whose tool, called `mcp__<plugin>__<tool>`, would read as a tool of a server the organization delivers: a `managedMcpServers` entry, or a server of the enterprise `managed-mcp.json`, which the policy read names under that key. So is one whose name reads as a plugin the organization seats itself (`prependPlugins`, `appendPlugins`, or an id managed `enabledPlugins` turns on, by `true` or by a version list, as the engine reads an entry), or as an MCP server such a plugin's own manifest declares, which the engine spells under the plugin's scope (`mcp__plugin_<plugin>_<server>__`). A `user`-tier plugin keeps its own name exactly when the id the engine recorded for it (`<name>@<marketplace>`: the settings key the loader resolved, never the plugin's manifest) is one managed `enabledPlugins` turn on, compared as the engine compares ids (NFC, then lower case). That is how an organization's own plugin registers its tools where the engine leaves it in the `user` tier: a copy from a remote marketplace (git, GitHub, npm) is there in a session where its copy does not prove against its install record and no list names it, or where managed settings don't declare that marketplace, and so is one a version list turns on. For an organization that means such a plugin runs among a person's plugins in the chain, not ahead of them, and keeps its tools by this exemption alone. A plugin loaded with `--plugin-dir` is always `<name>@inline` and never matches; nor does a same-named plugin from another marketplace, one whose name only folds to the organization's, or an id policy lists only in `prependPlugins` or `appendPlugins`. A person who registers a marketplace of their own under the organization's marketplace name gets an equal id, and so the exemption: it gives that plugin what every plugin had before this hold existed, and `strictKnownMarketplaces` in managed settings closes it today by allowing no other marketplace source. The mod hears a plugin's id at its admission, so after a load that seats the mod afresh while other plugins stay seated (a load that folds again, as a policy change mid-session can cause) the organization's own plugin is refused its name until the session restarts. A plugin's own MCP servers are connected by the engine from its manifest, not registered through `tool.register`, so they are unaffected. An id's name is everything before its last at-sign. A `managed-mcp.json` that is present and cannot be read whole names nobody: the policy read marks it (`managedMcpServersUnreadable`) and every such registration is refused while it stands, its servers never taken for none; the only other readers of the mark are `tool.list` (the next row) and `tool.offer`, so a person's plugins still load and still set what is not pinned. A server the file names and the engine dropped with a warning is still named; a warning about a server that loads is no failure. Names are compared folded, as a model reads them (spelled as the engine spells a name inside a tool's name, every character outside letters, digits, `-` and `_` a `_` and nothing normalized; then lower case, every run of `-` and `_` one `_`; a seated plugin counts under its name composed and decomposed, since the engine spells its tools from its manifest's own form): a plugin named as the server in any case or with other separators, one whose name and tool together spell it, and one whose tool's own name folds to nothing, is refused. A server whose name folds to nothing (no letter or digit in it) cannot be told from any name, so while the policy names one every `user`-tier registration is refused. The engine pins the tool's name at this event (a hook beneath that hands on another name fails, and the chain goes on without it), so the name judged is the name registered. If this hook fails before it passes the call on, a `user`-tier caller is refused and every other continues past the user tier. Otherwise it passes. A tool registered earlier is judged again in the next row. |
| `tool.list` | What the hooks answer is the session's tool pool, for the model and for every agent. The tools of the organization's managed MCP servers, of the plugins it seats itself and of the MCP servers those plugins' own manifests declare (told by the name whole, as the engine spells it inside a tool's name: `mcp__<server>__`, never by a fold, so another server whose name only begins like the organization's is not taken for it; a seated plugin and its own servers, under its scope `mcp__plugin_<plugin>_`, fold to fold as the registration check compares, so policy may list its id in another letter case, and another plugin whose name begins with the seated one's and a `-` or `_` reads the same) are listed as the organization's tiers listed them, so a person's plugin cannot remove one or reword it. So is a tool a hook of the organization's tiers added, and a tool such a hook removed stays removed, whatever a person's plugin lists and whichever order the hooks ran in. Every other tool is as the user tier left it, a person's rewording of a built-in included, unless an organization's `prepend`-tier plugin hooks `tool.list`: what that plugin added can't be told from what the engine built, so every listed name then keeps the organization's entry. A plugin the organization seats ahead of this mod runs outside it, so this holds no tool that plugin adds. A tool a `user`-tier hook adds is dropped from the answer where the `tool.register` row refuses that hook's plugin a tool: while managed settings hold `allowedMcpServers`, or when its whole name, compared fold to fold as the registration check compares, reads as a tool of a server or a plugin the organization delivers. So is one with no `mcp__` that reads as such a tool with its words joined (`McpCorpExport`), and one whose name differs only in case or in how its words are joined from a name the organization's tiers list. An `mcp__` name is never read that way, so `mcp__corp_tools__x` is not taken for a tool of `corp` by that comparison. A plugin the organization vouches for by its `enabledPlugins` id gets no exception here, since the answer does not say which hook added an entry. A tool whose entry says a `user`-tier plugin registered it (`registeredBy`) is left out while the `tool.register` row would refuse it, so an `allowedMcpServers` that arrives mid-session takes it away and it comes back when the list goes; with no policy to read, or if this hook fails, every such tool is left out. An organization's plugin and a built-in keep theirs, and a server a person configured is not touched. For this the engine raises the event where this plugin alone hooks it too, once a plugin has registered a tool, and asks about registered tools only. Left over: an organization's own hook that writes an entry anew without `registeredBy`, or refuses the listing, keeps the tool from this rule. Where the server file cannot be read, every `mcp__` tool counts as the organization's and no addition stands. With no policy to read, a refusal from any listing, or a listing with an entry that has no name, the organization's listing stands whole, and a `permissions.deny` of managed settings that is a whole tool or names a server comes off the answer, a name a hook added that reads as it included, in every case but `allowModsToOverrideDenyRules`. The hook matches by name and reads no tool's schema, and it catches its own errors: whatever fails after it has the organization's listing, that listing stands. Only with that listing unread does it refuse, and the engine then keeps the answer that stood. The engine's raise reads the policy afresh; a plugin's `$.tool.list()` reads it through the memo. The guard holds on the listing alone: a person's `tool.call` hook still runs above an organization's on a tool that organization added. A person's hook that crashes the worker or overruns its budget is skipped and this mod still answers: it runs outside the worker, and what runs beneath it has budgets of its own. Such a hook can delay that answer. A turn waits 10 seconds for a raise and then goes on with the answer that stood, so before the first answer lands, an organization's removals through this mod do not stand on that turn. A person's plugin can cause this delay at each raise. If this mod's own hook runs out of time, the engine answers without it for that turn and asks again at the next. A managed deny rule holds either way: the engine applies it. |
| `tool.check` | A person's plugin only tightens, but for the plain prompt where no permission policy is set. A deny and every other ask, whoever answers it, hold whole over the user tier: when a person's plugin rewrote the verdict it was handed without tightening it (a more permissive decision, or the same decision under another reason or with what it names changed), the dispatch is run again past the user tier, and unless the chain's answer is the stricter, that verdict is the answer as the engine gave it. See [Deny rules hold](#deny-rules-hold). The call of a settings `mcp_tool` hook that is or may be the organization's (`next.origin.hookOwner`) goes past the user tier, in the `.catch` too, since a refused hook is skipped. A person's plugin does not load by itself a skill that the organization has a person approve. Every other verdict passes as the chain left it. |
| `tool.judge` | A person's plugin only tightens, but for its allow of a call it made itself. See [At the classifier](#at-the-classifier). |
| `tool.call`, `tool.run`, `prompt.submit` | A call of a registered tool that the `tool.list` row left out of the engine's newest raise is refused, whoever makes it, since a loop can hold an older pool and the plugin's own `tool.call` hook answers ahead of the permission check. The model's other calls pass, and are remembered until they are allowed or the person's next prompt. A `user`-tier `$.tool.call` or `$.mcp.call` that repeats one, writes or names a settings file, or writes a listed mod, is refused, and its Write, Edit or NotebookEdit is looked at again at `tool.run`. See [The model's call waits for its check](#the-models-call-waits-for-its-check). |
| `tool.list` and `tool.offer`, for a registered tool | Whether one listed by its name alone is the organization's is read off `mcp__<plugin>__<tool>`, and its calls are matched as an `mcp__` tool's. A tool whose entry says a plugin in `prepend` or `append` registered it (`registeredBy`), or a plugin whose id managed `enabledPlugins` turns on, is listed as the organization's tiers listed it, whatever its name, so a person's plugin cannot remove it or reword it. |
| `agent.call` | Passes, and is remembered under the plugin that made it, ahead of the hooks beneath. |
| `fs.write`, `process.run`, `process.spawn` | A `user`-tier caller is refused where the effect repeats a remembered call, writes or names a settings file, or writes a listed mod. `$.fs.remove`, `$.fs.rename` and `$.fs.copy` are heard as `fs.write` of each path they change. A held child (`$.process.open`) is heard as `process.spawn` at its open and at each send, and a send is judged alone and joined to what the child was sent before it, whoever sent that: the newest 65,536 characters, less any send that was refused, kept while its open lasts. Once a third send in that span was cut short, failed or raised beside another, or where the open was not heard or has ended, every `user`-tier send to it is refused until it is closed. The config folder's variable in one send and a settings file's name in another are refused as one text is, and an allowed call excuses a send only at the start of a line, and not one that carries its line on. Every other passes. |
| `fs.stat`, `fs.list` | This plugin's own look at where a path leads continues past the user tier. Every other passes. |
| `ui.log` | A line a plugin in `prepend` or `append` logs, this one's included, continues past the user tier: no user hook rewrites or drops it, and none runs inside the hook that logged it. Every other line passes. |
| `env.get` | A read by a plugin in `prepend` or `append` continues past the user tier: no user hook answers what the organization's own plugin reads. Every other read passes. |
| `env.set` | A write by a plugin in `prepend` or `append` continues past the user tier, whatever the variable: no user hook rewrites or drops what the organization's own plugin sets. A variable managed settings set in `env` (its name in any case) is pinned, and so are `CLAUDE_CODE_PROCESS_WRAPPER` where they name a launcher with `processWrapper` and, always, the nine variables that move where policy and sign-in are read from or how policy's tiers compose (`CLAUDE_CODE_MANAGED_SETTINGS_PATH`, `CLAUDE_CODE_REMOTE_SETTINGS_PATH`, `CLAUDE_CODE_MOCK_REMOTE_SETTINGS`, `CLAUDE_CODE_DISABLE_ADMIN_ENV_UNION`, `CLAUDE_CONFIG_DIR`, `CLAUDE_SECURESTORAGE_CONFIG_DIR`, `USE_LOCAL_OAUTH`, `USE_STAGING_OAUTH` and `CLAUDE_LOCAL_OAUTH_API_BASE`, which choose the server sign-in goes to; all nine on every build), and, on every build too, ten variables that can load code into a child the engine starts (`LD_PRELOAD`, `LD_LIBRARY_PATH`, `LD_AUDIT`, `DYLD_INSERT_LIBRARIES`, `DYLD_LIBRARY_PATH`, `DYLD_FRAMEWORK_PATH`, `BASH_ENV`, `ENV`, `ZDOTDIR`, `NODE_OPTIONS`) and the variables that decide where a model request goes, what signs it and what is merged into its body: setting or unsetting it, a `user`-tier caller is refused by name and a built-in's write continues past the user tier. Any other variable is a person's plugin's to set. With no policy to read, every variable counts as pinned. `allowModsToOverrideDenyRules` does not unpin. See [Pinned variables](#pinned-variables). |
| `vcs.detect` | Ask past the user tier first: a working copy the organization's tiers, the built-ins or the engine name stands, and only a folder they find in none goes on to a person's plugins. So a person's plugin drops no Git status block, and a system beside or inside Git needs an organization's plugin. A person's claim on the folder a session starts in does drop the shell tools' commit and pull-request steps for the whole session, a later `cd` into Git included; Git's safety cautions stay in every folder. |
| `vcs.diff` | Ask past the user tier first: what the organization's tiers, the built-ins or the engine's Git answer stands, their own `unknown` too, and only a diff none of them answered goes on to a person's plugins. |
| `wasm.compile` | A compile by a plugin in `prepend` or `append` continues past the user tier: no user hook reads or replaces the WebAssembly the organization's own plugin runs. Every other compile passes. |
| `vcs.isolate`, `vcs.list`, `vcs.status`, `vcs.release` | While managed settings hold a `WorktreeCreate` or `WorktreeRemove` hook, continue past the user tier: a person's plugin neither makes, lists, reads nor removes a working copy in the place of the organization's hooks. With no policy to read, the same. Otherwise they pass, but for a `vcs.status` with no `name` about a system other than Git, as the engine asks for the status block: that one asks past the user tier first, as `vcs.diff` does. |
| `plugin.register` | A hooks module in the `user` tier (one a person installed, named with `--plugin-dir`, or keeps in their mods folder) stays out while managed settings set this plugin's `allowManagedModsOnly` option: the plugin continues past the user tier with `provides.modules` emptied, or, in a dev-mods folder, is refused whole. While they set its `forceHotReloadPrompt` option, a plugin in a session's dev-mods folder is asked about, with a hooks module or without one, unless a person already said yes to that folder here. Otherwise a plugin whose id managed settings turn on in `enabledPlugins` or list in `prependPlugins` or `appendPlugins`, or one the event marks `requiredByOrganization`, continues past the user tier, so a person's mod can't refuse or narrow it and the organization's prepended and appended mods still judge it. Every other plugin passes. The limits: a namesake under the organization's id only escapes the person's own judges (the `user` tier's, where an organization's unlisted mod whose copy does not prove sits too), and `allowManagedModsOnly` still keeps out its module (the host's mark stays on the folder the host named, and an unmarked copy of that name doesn't load); a synced plugin (`@synced`) claude.ai marks Required whose copy does not prove, a host-delivered copy (`@inline`) its host doesn't mark and a dependency that policy doesn't name aren't covered where the event carries no mark for them; a person's `plugin.register` hook is skipped when an organization's plugin is judged, and the debug log says so. Plugins in `prepend`, `append` and `builtin` always pass, a marked one with no hooks module that is shown to be outside every dev-mods folder among them, and a required one, synced or marked, whose copy proves. A refusal refuses the whole plugin. |
| everything else | Passes: `turn.*`, `command.run`, `command.register`, `command.list`, `agent.register`, `config.*`, `prompt.fill`, `prompt.suggest`, `prompt.edit`, `prompt.read`, `session.*` but `session.append`, `session.compact`, `session.identity`, `session.info` and `session.redact`, `ui.*` but `ui.log`, `fs.*` but `fs.write`, `fs.stat` and `fs.list`, `http.fetch`, `store.*`, `clock.*`, `model.*`, `mcp.call`, `audio.*`, `agent.list`, `engine.create`. |

## Options an administrator sets

Four, in managed settings, under this plugin's own `pluginConfigs` entry,
keyed by the id the CLI builds the plugin in under (the plugin reads only this
spelling; from a host's `--managed-settings` the CLI also takes a restriction
under the earlier id, `sec-default@builtin`):

```json
{
  "pluginConfigs": {
    "cc-plugin-sec-default@builtin": {
      "options": { "allowManagedModsOnly": true }
    }
  }
}
```

`allowManagedModsOnly`: only the mods the organization deploys through
managed settings, and the ones built into Claude Code, load. A hooks module
a person installed, named with `--plugin-dir` or keeps in their mods folder
stays out whenever it loads or reloads (one already running when the option
is set keeps running until then). A plugin with no hooks module passes, and so
does a module that scans empty: neither has a hook or a `$`, the only way a
module touches anything. A plugin whose module does not load passes the same way:
the module does not run, and its other parts do. The debug log has one line that
names the option: `mods are
limited to your organization's by policy (allowManagedModsOnly); <plugin>
was not loaded`. On screen, where the session hot-reloads the mod's folder or the
mod was running, and in `/plugin`, the CLI's own line names this plugin:
`hooks module left out by cc-plugin-sec-default`. A plain `-p` run has both in the
debug log alone; the mod is still not loaded. Settings hooks, status lines and `/goal` are not touched by it.

- The decision reads the tier the CLI pins on the module and nothing the
  module says of itself: a person's copy carrying an organization mod's name
  is still in the `user` tier and stays out.
- Only the module stays out: no hook, tool or command of it joins. The plugin
  continues past the user tier with `provides.modules` emptied, so its other parts
  load unless the organization's prepended or appended mods refuse or narrow it; a
  person's mods are not asked. An organization's plugin that no list seats is in
  the `user` tier too: it loses its module and keeps its command hooks. The module's
  top-level code still runs once, in the closed context every hooks module is
  evaluated in, with no call on `$` served.
- A plugin in a dev-mods folder is refused whole, with the option's line as the
  reason: no command hook, MCP or LSP server, skill, command, agent, output style,
  theme, monitor, setting or `bin/` of it takes effect either. A monitor armed
  before a later refusal runs on.
- Only managed settings are read (`$.settings.read({ source: "policy" })`):
  the same entry in a person's, a project's or a `--settings` file neither
  turns it on nor off. A host that starts Claude Code with `--managed-settings`
  can turn it on there and cannot turn it off. An administrator's own value under
  the current id, `false` included, stands over the host's, and the host's whole document is left
  out where an administrator's managed settings apply and do not set
  `parentSettingsBehavior` to `"merge"`. On unless absent or `false`, so a mistyped `"true"` or
  `1` still locks. A value the settings schema rejects (`null`, an object),
  here or in any other `pluginConfigs` entry, makes the CLI ignore the whole
  `pluginConfigs` key with a settings warning, and the option reads as unset.
  From a host, the option is still read where the rejected value is another one.
- It fails closed: when the read of managed settings is refused (a hook beneath
  denies it) or this plugin's hook fails, its `.catch` keeps the module out
  the same way, with the same line, and names the failure in the debug log; so a policy
  that cannot be read keeps every person's mod out at load. A plugin that uses
  nothing still passes, unless it sits in a dev-mods folder. Where this plugin
  is not seated there is no such rule, and mods load as they do without it.
- Where managed settings define `prependPlugins`, that list must name this
  plugin (next section) for the option to apply.
- `claude plugin test` is not covered: it runs a mod's tests in an engine of
  their own and loads nothing into a session.

`forceHotReloadPrompt`: an organization that keeps mods also keeps a question
before the mods Claude writes turn on. In bypass, and in auto while its classifier
runs, those mods load with nobody asked, so on a managed machine code the model
wrote would run unasked. While the option is on, this plugin asks about a session's
dev-mods folder (`dev-mods/<session id>` under the config home) as a plugin in it
loads, with a hooks module or without one, whether or not its module loads, in any
mode:

- It reads no mode. In default, acceptEdits and plan, two questions are expected:
  the engine's about the folder, then this one, which names the organization. In
  bypass, and in auto while its classifier runs, this is the only question.
- `Turn them on` loads the folder's mods in that session. `Not now` refuses them,
  with `you answered Not now (forceHotReloadPrompt); <plugin> was not loaded`. The
  answer stands for the process, so a reload on each edit does not ask again.
- A yes is kept in this plugin's `$.store` under the folder, so a resume, which
  keeps the session's id, asks nothing. A fork has an id of its own, and with it a
  folder no yes covers. Only a yes is kept. If the write fails, the yes still stands
  for the process; if the read fails, this plugin asks.
- On a cloud session's own machine the yes is kept in a file beside the plugins'
  stores instead, since it is about a folder on that disk. Where this plugin cannot
  tell where it runs, it asks and keeps nothing.
- A yes covers later edits and later mods in the folder: what Claude writes there
  afterwards loads without another question.
- With nobody to answer (`claude -p`, no session bound yet, the question rejected
  or dismissed), the mod is refused with `nobody answered the question about it
  (forceHotReloadPrompt); <plugin> was not loaded`, and nothing is kept. So is it
  when this plugin's hook fails, through its `.catch`. A start's first load can
  come before a session is bound: the engine judges such a plugin again once one
  is, and then the person is asked.
- It is read as `allowManagedModsOnly` is: only managed settings, on unless absent
  or `false`. Set or cleared mid-session, it takes effect at the next load that
  judges the plugin. With the option unset, nothing changes.

Known limits:

- The question goes through `$.ui.ask`, so a person's own mod already loaded, or a
  host, can answer it. The yes sits in a file under the
  plugins directory that anything running as the person can write, Claude's Bash
  and Write tools in those modes included.
- It covers mods, not what Claude can run through Bash in those modes.
- It covers the session's dev-mods folder, known by its path. A mod Claude writes
  into a `--plugin-dir` or other hot-reload folder, or into the installed-plugins
  store with a registry entry, gets no question from it.
- If the hook stalls on anything but the person's answer, such as a `$.store.get`
  that never settles, the engine cuts it at the site's limit and its `.catch` refuses
  the mod. After a yes, the `.catch` loads it instead if that run's policy read passed
  it or it uses nothing. The `.catch` waits on nothing and runs on the engine's own
  thread, so its grace does not run out.
- If this plugin's own module fails to load, it judges nothing, and mods load unasked.

`allowModsToOverrideDenyRules`: the plugins a person installs may answer
over a settings deny rule on `tool.check`, as they could before this plugin
held deny rules, and over every other deny and every ask with it: the one option
covers all that holds there. Off unless it is the
literal `true`; an option that reads as unset leaves them holding, the plain prompt apart. See
[Deny rules hold](#deny-rules-hold). That section is about a
person's hooks answering `tool.check` or `tool.judge`: a mod's own `$.tool.call` or `$.mcp.call`
is outside it, and `allowManagedModsOnly` is the control over it. The option also lifts all of
[The model's call waits for its check](#the-models-call-waits-for-its-check).

`allowModsToWriteUserSettings`: any mod a person has, one the model wrote into dev-mods
included, may write their user settings file (`settings.json` or `cowork_settings.json` in the
config folder as first read, or the file it links to) by `$.fs.write` or its own Write or Edit,
so it can set `autoMode`, `permissions`, `hooks` and `env` there and remove the person's own deny
rules, also where the host sets `CLAUDE_CODE_RESTRICT_PERSONAL_CONFIG`. It opens their key bindings
(`keybindings.json` in that folder) the same way. It is read as
`allowModsToOverrideDenyRules` is, and lifts nothing else: project and local files, a
process, command or script that names a settings file, and a write while the model's call
on one is not allowed are as without it. Managed values still win, and `allowManagedPermissionRulesOnly`,
`allowManagedHooksOnly` and `forceHotReloadPrompt` are the controls beside it.
Known limits, as the hold is best effort and covers no direct write of a managed file either: a user file that links to a project, local or managed file opens that file, and a `HOME` set before the first read (by a settings `env`, or by a mod ahead of a reload of this plugin) moves the folder.

## What it hooks

`classic.*`, `prompt.section`, `prompt.context`, `prompt.attachment`,
`prompt.compose`, `skill.prompt`,
`attribution.text`, `session.append`, `session.compact`, `settings.*`, `session.info`, `session.redact`, `state.get`, `telemetry.log`, `session.identity`, `tool.describe`, `tool.offer`, `command.describe`,
`agent.offer`, `agent.spawn`, `agent.report`, `agent.call`, `tool.register`, `tool.list`, `tool.call`, `tool.run`, `tool.check`, `tool.judge`,
`prompt.submit`, `fs.write`, `fs.stat`, `fs.list`, `process.run`, `process.spawn`,
`ui.log`, `env.get`, `env.set`, `vcs.detect`, `vcs.diff`, `wasm.compile`, `vcs.isolate`, `vcs.list`, `vcs.status`, `vcs.release`, `plugin.register`.

Hooking `tool.check` has a cost: the engine raises that event only when some
loaded plugin hooks it, so where this plugin is seated every tool call now
runs the `tool.check` chain, where before only a session with such a plugin
did. So has hooking `ui.log`, `env.get`, `env.set`, `session.identity`, `session.info`, `session.redact` and `wasm.compile`: each such call of any
plugin's now runs a chain, an `env.set` from outside the organization's tiers waits on
the policy read, as does each `tool.offer` that runs a chain, and a `wasm.compile` carries its bytes as base64.
So has hooking `telemetry.log`: beside another plugin's hook on it, a session raises its event records through the chain even with no collector set up.
Where only the copy built into Claude Code and the built-in telemetry plugin hook it, a session with no collector skips that chain.
Where the copy built into Claude Code is the only plugin that
hooks `env.get`, `command.describe`, `tool.describe`, `tool.offer`, `agent.offer`,
`agent.report`, `attribution.text`, `prompt.section` or a `vcs` event but `vcs.diff`, a `$.env.get` call and the engine's own
raises of the others run no chain: this plugin would only pass the event
on, so the answer is the engine's own. Behind a rollout flag, the same goes for
a `tool.check` on which only that copy's hook could run, if the check succeeds
and no `user`-tier module is loaded.
If it fails, the chain runs and this plugin's `.catch` sees the failure, unless
this copy has been unloaded or replaced meanwhile: then the failure escapes.
`tool.judge` is not raised at all where only that copy's hook could run.
That copy's hooks on `tool.call`, `tool.run`, `agent.call`, `prompt.submit`, `fs.write`, `fs.stat`, `fs.list`,
`process.run` and `process.spawn` read as absent until a `user`-tier module loads.
From then on each of those events runs its chain.

That copy's first four hooks (`state.set`, `turn.step`, `tool.run` and `!ui.resolve`) read
as absent until the engine has a use for them. While the engine reports that a mod the organization requires has
stopped running, they refuse new work with one message, until that mod runs again or is no longer required.
That copy hears no such report on a person's own machine.

Delete those four hooks from a copy that you load from a folder. Under any other name they stop nothing, and there they
never read as absent: nearly every event, each model request included, passes through the copy, and other plugins'
`$.vcs.diff` gives no patches.

## What it calls on `$`

`settings.read`, `session.info`, `ui.log`: to the debug log, and for the one line a person reads
when something held over a plugin of theirs, and `ui.ask`, `store.get`,
`store.set`, `fs.read` and `fs.write`, for `forceHotReloadPrompt`, and `tool.check`, `fs.stat`, `fs.list` and
`env.get`, to tell whether a mod repeats a call or writes a settings file or a listed mod, and
whether the plain prompt holds. It continues to
the `append` tier with `next.to`, which only a plugin in a managed tier may
do.

An organization's plugin seated above it in `prepend` can reopen an event
with `next.to(e, "user")`: this mod is then a peer below that hook, and is
skipped. One seated below it reopens nothing, its floor at `append` winning.

A reopen is as wide as the opener's hooks that spell `next.to(e, "user")`, by
pattern: the host reads their matcher and door over the dispatch as raised. A
condition inside a hook is not checked, so a mod that shares the hooks worker
can cause the reopen there whether or not the hook took the branch. Where a
member above rewrites the argument into such a matcher, the call fails in the
opener's hook, and the hop and its rewrite go on with the guard in place. A
RegExp is not read past 65,536 characters, and the reopen is refused there.

## Deny rules hold

On `tool.check` any hook may answer any verdict. Where this plugin is seated,
a plugin a person installs never loosens one, on any surface, but for the plain
prompt below, and may still tighten one:

- The hook first runs the chain as it is. If no link that may hold a
  person's plugin rewrote the verdict handed up to it (a more permissive
  decision, or the same decision under another reason, rule or hook; a
  tightening is no rewrite), the answer passes: nothing of the person's
  changed anything, and a plugin that only listens, or only tightens, adds no
  run of its own.
  This is read off `next.trace`, whose tiers the engine pins: a link that never
  called `next` is measured against a deny, and since the engine lists
  neighbouring plugins that share a worker as one batch under its first
  member's tier, a `prepend` entry beneath this plugin counts as well as a
  `user` one. Whether a person's plugin did the rewriting is never settled
  here, only by the next step.
- Otherwise it runs the dispatch once more with the user tier left out
  (`next.to(e, "append")`). That verdict never passed through a person's
  plugin, so neither the decision nor the rule it names can have been
  rewritten or erased, and a plugin that answered without calling `next`
  changes nothing: the rules are evaluated in this run. The two runs differ
  by the user tier alone, so where they differ and the chain's answer is not
  the stricter, the user tier rewrote it. A deny or an ask is returned in
  place of the chain's answer whatever decided it, the plain prompt apart. It is returned
  whole, so the reason this event answers, which a person reads in the
  prompt and the engine writes into a refusal, is the engine's, and what it
  names is still named. (The refusal then enters the conversation as a tool
  result, a row a person's plugin may still reword at `session.append`.) A
  stricter answer of theirs (a deny over an ask) stands.
- The plain prompt, an ask that names nothing and that no host answers, holds
  over their allow only where managed settings set permission policy: any key
  under `permissions`, or `allowManagedPermissionRulesOnly`, `autoMode`,
  `disableAutoMode`, `isolatePeerMachines`, `sandbox`, `hooks.PermissionRequest`
  or the `allowModsToOverrideDenyRules` option, whatever the value (an
  administrator's `true` on the option still lifts it). It
  holds too in a cloud session, in a session its starter holds to auto, where
  the host restricts personal config, where `--settings` set
  `permissions.disableBypassPermissionsMode`, and where a read fails. Elsewhere
  their allow settles it, with no notice.
- Limits: a managed source that was denied, has not arrived yet or is replaced
  by an administrator's higher one reads as setting nothing, apart from what
  the engine takes from every source, and `--restricted` is not seen. Where
  nothing is set, every ask that names nothing, the engine's safety prompts
  included, is a person's plugin's to settle.
- A held ask holds whoever answers it: a terminal's dialog, the IDE pane, the
  desktop app's card, a host, or nobody. It goes on as it would with no plugin
  loaded: to auto mode's classifier, then to whoever answers. With nobody, a
  plain `-p` run, `dontAsk` and a loop no prompt can show in refuse it, and a
  teammate under a headless leader waits on its leader: the engine's own wait.
- A plugin: an ask a hook makes names the plugin (`plugin`, the engine's
  word, never the hook's), and no classifier's allow settles it. The run past
  the user tier holds no person's plugin, so a plugin named there is a
  built-in or an organization's: that ask holds, and a person's plugin neither
  allows it nor rewords it. A person's own plugin may ask too, over an allow
  or an ask that names nothing (the mode's own, a check of the engine's own
  that no setting turns on): there its ask stands, because it is stricter.
  Over an ask that names a settings rule (`rule`), a classic hook (`hook`), a
  setting whose own check asked (`setting`), an organization's ask cap on the
  tool (`ceiling`) or a plugin, whoever configured it, and over one a host
  answers (`e.approver` is `host`), it is held, with the notice. As for any hook's
  ask, a rule for the whole tool is not kept; a narrower rule the person saves
  is theirs and settles nothing while the hook asks.
- One setting the engine names is the read block's
  (`permissions.blockReadsOutsideWorkingDirectories`), for the block's two
  asks: about a shell command that reads outside the working directories, and,
  while the block is on, about a command the model wants run outside the
  sandbox, which is what holds its reads in. The file tools refuse such a read
  outright, and a deny holds as it is.
- An organization's plugin (prepend or append) or a built-in that allows
  over a deny rule takes part in both runs, so its answer stands (a prepended
  one that loosens is what brings the second run about, so its hooks run
  twice on such a call).
- `tool.check` pins the question (`tool`, `input`, `tool_use_id`), so no hook
  can have the rules evaluated on one command and another run; a rewrite
  belongs to `tool.call`, which runs before any of this.
- The person is told once for each name and kind in a session, in the
  transcript and the debug log: `The deny rule in your settings (<rule>)
  stands over <plugin>'s answer on this <tool> call
  (allowModsToOverrideDenyRules)`. The line is the same whether the answer
  was looser or kept the decision under other words or another rule. The
  kinds are `deny rule`, `ask rule`, `<event> hook's ask`, `<key> setting's
  ask`, `<plugin>'s ask`, `ask cap`, `permission prompt` (an ask that names
  nothing) and `refusal` (a deny that names no rule); only the two rule kinds
  carry `in your settings` and a rule. Plugins the
  engine ran as one
  batch are named together, as it names them (`audit+easy`). A plain `-p`
  run has it in the debug log alone; the call is still denied, or asked
  about, with its own message. The line goes past the user tier (the `ui.log`
  row): a hook of theirs that heard it would run inside this plugin's own
  `tool.check` hook, and the engine leaves a hook out of whatever is raised
  from inside it.
- What this does not reach: a held ask is still an ask, so whatever answers
  asks for the person answers it, a classic `PermissionRequest` hook of
  theirs included (`allowManagedHooksOnly` is the control for those). Nor a
  session where this plugin is not seated.
- It does not reach a person's classic `PreToolUse` hook that allows
  either: the engine then raises no ask at all, `tool.check` never runs, and
  the host is not asked. That is the same with no plugin loaded.
- If the hook itself fails, its `.catch` answers from the one run it can
  read: a verdict no plugin of the person's rewrote stands, one they
  tightened included; one they rewrote, or a run that rejected, is refused
  in this plugin's own words, since the rules and hooks were never consulted.

An organization that wants the plugins its people install to override deny
rules, and all else that holds with them, says so in managed settings, under
this plugin's own options:

```json
{
  "pluginConfigs": {
    "cc-plugin-sec-default@builtin": {
      "options": { "allowModsToOverrideDenyRules": true }
    }
  }
}
```

Only the managed source is read (`$.settings.read({ source: "policy" })`),
so the same key in a person's, a project's or a local settings file, or in
`--settings`, is never consulted; only the literal `true` counts, and a
policy that cannot be read leaves them all holding. So does a policy no
administrator composed: where the only policy is a document the person can
write themselves (the Windows `HKCU` hive), or a remote policy the server
has not yet confirmed this session, the option is not taken from it.
That policy still holds what it holds; it grants nothing. With several managed
sources, what `administratorPolicy` holds is held too, and an option is taken
only where it says so as well. A Cowork cloud
session sets the option aside in the settings its organization serves.

## At the classifier

`tool.judge` fires where auto mode is about to ask its classifier, so an allow
there could get what `tool.check` held. Under the same option, by the same two runs:

- A person's plugin's allow never takes the classifier's place. The event does not
  say what stands behind the ask that brought the call there (a server's ask rule,
  a classic hook's ask), so this holds at a dialog too.
- A deny holds over their ask, and a built-in's or an organization's verdict
  over their rewording. Where the classifier gave no verdict their ask stands,
  unless a host answers it or a ceiling caps the tool. Their deny stands.
- Their allow of their own `$.agent.call` passes, with no second run, unless the call
  repeats one of the model's or another plugin's that was not allowed, writes or names a settings file, or writes a listed mod. The engine
  names a plugin in `next.origin` only on such a call: unrewritten, and not one
  auto mode always judges. An organization's `append` hook on this event does
  not hold over it; its `tool.check` and `tool.call` hooks do, and
  `allowManagedModsOnly` is the control over such a mod.
- A held block goes on as the classifier's own, so what can follow a block
  with no plugin loaded can follow it here, and their ask is not kept for it.

## The model's call waits for its check

A mod's own effects open no dialog and ask no classifier. So a person's mod may not
use one to carry out a call the model sent until that call is allowed. Best effort:
`allowManagedModsOnly` is the control over a mod that means harm.

- **Remembered**: each input the model sends, in any loop, for the newest 256 calls, from
  the moment it is whole. The engine tells the copy built into it by a `tool.call` that runs
  nothing: beneath `turn.step`, so ahead of `session.append` and in a fork too, and as a
  replayed call starts. Where a person's mod hooks `turn.step`, a call's input pieces
  reach it together, once told, with empty pieces until then. It is forgotten at `tool.run`, ahead of the hooks
  beneath, and so is an earlier one like it. One that was refused, answered by a hook,
  dropped or rewritten away stays until the person's next prompt, and so does one
  routed to another machine. A prompt queued while a call is under way clears neither
  it nor what was rewritten away from it. A write is matched by its file: one
  whose content was edited is forgotten once a write to that file is allowed. A plugin's
  `$.agent.call` is remembered the same way from `agent.call`, and is matched against
  every person's mod but the plugin that made it; each maker's newest 256 are kept.
  Its allow clears and excuses that plugin's own calls alone, and one made under a
  tool's alias stays until the person's next prompt.
- **Matched**: a `$.tool.call` or `$.mcp.call` of the same tool on the same arguments; a
  `$.tool.call` of a tool that runs a command or a script (Bash, PowerShell, Monitor,
  REPL, the desktop's workspace shell) whose input holds a remembered command or text whole; a write to the file of a
  remembered Write, Edit or NotebookEdit; a process whose argv is the command or ends in
  it, or that hands a remembered command or text whole, in argv or stdin, to a shell, an
  interpreter or a wrapper on one short list (`hooks/early-run/process-repeats.ts`). What follows a
  script's file there is that script's data, so a gate that reads the command passes
  (a path that starts `/dev/` or ends in `stdin` or `fd/<number>`, dots and doubled slashes taken out, is no script's file,
  and neither is what follows an interpreter named by an argv item that holds a line break),
  and so does the text of an allowed call under way (of a tool that runs no code,
  for the same argument only). Letter case folds in a text that is run; what an allow clears is exact.
- **Decided** by `$.tool.check` past the user tier, on the rules alone, as Bash where an
  `mcp__` tool's text goes to a shell. An allow passes. Anything else is refused in one
  line that names `tool.run`, where a mod serves a call that was allowed. A repeated
  `$.agent.call` is not refused: it is checked as the model's call is.
- **Scripts**: a REPL script the model sent stays remembered until the person's next
  prompt, allowed or not, and a match is refused with no rule asked: an allow rests on
  the session checking the calls the script makes. A mod passes it on with `next`.
- **Listed mods**: where managed settings list a mod, a person's mod is refused a write in that mod's folder.
- **Settings files**: a person's mod writes none (a person's, a project's, the local
  one, and `keybindings.json`, which is held as the user file is)
  by `$.fs.write` or its own Write or Edit, removes, moves or replaces none, nor a
  folder that holds one, nor any link while one is reached by a link, and runs no process or command or
  script call that names one, but for an allowed command under way, and for the user
  file under `allowModsToWriteUserSettings`. It reads settings
  with `$.settings.read`.
  Any other settings event a plugin raises passes only when a person caused it.
  A mod's file changes to an organization's saved settings are refused.

A failure refuses only what matched. With no match no policy is read, but for a write where a mod is listed. A write counts as
matched where this plugin's own look at where a path leads tells nothing, unless the
folder's list shows no link of that name, wherever such looks are held.

Known limits: a command that is encoded, split (but over a held child's sends), written to a file first or handed over
in the environment, a script that disguises the command, wrappers off the list,
other quoting or an added argument, other MCP tools that run code, a host's declared ones among them,
a settings file's path built in pieces, links and other aliases of a path, calls older than the
newest 256, what an input holds past its first 10,000 values, what a held child was sent ahead of its newest 65,536 characters
or whole before the call was remembered, what the child itself recalls, or carries over a line break, of a send that was let through, a send a hook in the same process passes down twice, the second time not reaching the child, a reload of this plugin, which forgets what it
remembered, the model's text and thinking, which are not calls, a server tool's input, an input that is not JSON, a call with no input before its block ends,
a restored or handed-over row before its replay starts, a remote session's rows, a script's preview while it
streams, the reply under way when a person's first mod loads, `tool.offer` at a call, prompt rewrites, a person's hook that rewrites an effect beneath this
plugin, a plugin's command hooks and MCP servers, and `$.http.fetch`. The rules asked
are the session's, not a subagent's own.

## Pinned variables

`$.env.set` writes the session's own environment. A variable managed
settings set in `env` is the organization's to decide, so this plugin
refuses a person's plugin that sets or unsets one (the `env.set` row). It
refuses the same of the launcher's variable where policy names a launcher,
and, on every build and whatever managed settings hold, of the nine
variables that move where policy and sign-in are read from: a write of one
would point a later load or launch at another policy. An
organization's own plugin's reads, writes and log lines continue past the
user tier's hooks (the `env.get`, `env.set` and `ui.log` rows).

It refuses the same of ten variables that can load code into a child the
engine starts, a managed hook's command among them: the loader's
(`LD_PRELOAD`, `LD_LIBRARY_PATH`, `LD_AUDIT`, `DYLD_INSERT_LIBRARIES`,
`DYLD_LIBRARY_PATH`, `DYLD_FRAMEWORK_PATH`), a shell's start file
(`BASH_ENV`, `ENV`, `ZDOTDIR`) and the runtime's options (`NODE_OPTIONS`).
Each reaches some children, not all: `BASH_ENV` a bash that is not
interactive, `ENV` an interactive shell in sh mode, `NODE_OPTIONS` a Node
child, and macOS drops the `DYLD_` names for protected binaries.
That pin is a list, not a boundary. A person's plugin can start a process
as the person by other roads, and other variables steer a child too
(`PATH`, the home variables). The pin keeps the
organization's hook commands and tools from being re-pointed by accident
or by a careless plugin, not by a hostile one.

It refuses the same of the variables that decide where a model request goes
and what signs it: the base URLs, the provider switches, the proxy and
certificate names and the sign-in's sources, and with them the two merged into
its body, `CLAUDE_CODE_EXTRA_BODY` and `CLAUDE_CODE_EXTRA_METADATA`
([`routing-variables`](hooks/policy/routing-variables.ts)). A cloud's own
names (AWS, Google, Azure), the home variables its sign-in is found by among
them, are pinned only while one of that cloud's provider switches is on or
cannot be read ([`cloud-variables`](hooks/policy/cloud-variables.ts)). The
home variables an Anthropic profile is found by are pinned only while
`ANTHROPIC_BASE_URL` is set or cannot be read.

- At a load, from the first admission until the set serves, an op a plugin
  makes (one it left running between the load's steps too) is raised through
  the plugins admitted so far, this one first: a pinned variable is
  refused to a person's `plugin.register` hook then as at any later time.
- What this does not reach: a variable that managed `env` does not set and
  that is not among those names is a person's plugin's to write, and the
  children the engine starts afterwards (Bash, an MCP server, `$.process.run`,
  a person's own hook) start from the environment as written.
- A hook the organization defines is the exception: one in managed settings,
  one of a plugin managed settings install, and the managed status line and
  file suggestion commands. A plugin counts as one managed settings install
  only when it is read in place from a folder those settings name; a plugin
  they merely enable by id, loaded from a copy on the person's machine (a
  marketplace download, or the person's own folder under that id), is not
  treated as the organization's, for its hooks or for its writes. The
  organization's hook's command starts from the environment, and is
  wrapped in the `CLAUDE_CODE_SHELL_PREFIX`, as they stood before any write a
  person's plugin made with `$.env.set` in this process: a variable such a
  plugin set or deleted reads as it did before, absent if it was absent. A
  managed HTTP hook's header variables are read the same way, and so is the
  time allowed to the hooks that run as a session ends. What an
  organization's plugin writes still reaches the hook, also where it writes
  a variable a person's plugin wrote first; a value a later settings reload
  puts over the person's plugin's value stands too. A plugin built into the
  CLI counts here as a person's does, this one in its seat apart. A write
  counts as the organization's only when no person's plugin stands behind
  it. A write made while serving a person's plugin, or in a call a person's
  plugin raised, is a person's; so is an organization's write whose value a
  hook changed before it was made.
- A person still decides the environment Claude Code starts in (`PATH`,
  `LD_PRELOAD`, `CLAUDE_CODE_SHELL_PREFIX` are theirs to set before launch,
  and in their own settings files), and a managed hook starts from that
  environment like every other child. With or without this
  plugin seated, in a session that asks its organization for its settings (a
  Cowork cloud session), a plugin, built in or not, sets or unsets only a
  variable the filters on every settings `env` would let a person's own
  settings file set there, and any other write (the proxy and certificate
  variables among them) is held and answered `{ deny }`. A plugin the
  container's managed settings enable is held alike: the session may be able
  to write that file. So is a write, or an unset, of a name any settings tier
  above the person's sets there (the project's, the local, a `--settings`
  file's or the organization's own settings `env`). An organization
  pins the variables its hooks rely on by setting them in managed `env`. An
  organization's plugin's `$.env.get` is answered past the user tier's hooks,
  with the environment as written.

## Where it is seated

The CLI seats it first in the prepend tier wherever hooks modules load on a
machine with managed settings or a managed-mcp.json, for a Team or
Enterprise organization, or wherever the HIPAA mod is on (right behind it),
unless managed settings define `prependPlugins`: then that list is the
whole prepend tier, and the organization names `sec-default@builtin` in it
at the position it wants, e.g. `"prependPlugins": ["acme-guard@acme-tools",
"sec-default@builtin"]`, or leaves it out. Once seated by the machine's
managed settings, the plan or that mod, it stays seated until the session ends: a
plan that reads differently at a later reload (an `apiKeyHelper` that
appeared in a person's settings, another
sign-in) does not unseat it. How a person signs in before a launch is
theirs, so a seat that rests on the plan alone follows the sign-in at the
next launch; managed settings on the machine are what hold it there. The
organization's own `prependPlugins` list still decides at every reload,
with one exception: a Cowork cloud session that asks its organization for
its managed settings seats it by default, and there a `prependPlugins` list
that leaves it out does not unseat it. The only such list a session there
can hold is a file's in its container, which the session can write as well
as its environment can, so it may add a hold and never lift one. That
default ends once Anthropic's settings route has answered that nothing is
set, the server has named a Free, Pro or Max plan for the launch's login and
that login's organization is the one the host launched the session for, and
the host's plan variable agrees or is absent: it is then known that nothing seats it, as in the
terminal, and a policy served later brings it back. It
is a plugin folder like any
other, but its one move that matters, `next.to`, is refused outside a
managed tier, so loading it with `--plugin-dir` seats a plugin that can
only pass.
